# Agents

A minimal educational implementation of LLM agents using the Claude API.

> **Note:** This is NOT an SDK, but a reference implementation of key concepts

## Overview & Core Components

This repo demonstrates how to [build effective agents](https://www.anthropic.com/engineering/building-effective-agents) with the Claude API. It shows how sophisticated AI behaviors can emerge from a simple foundation: LLMs using tools in a loop. This implementation is not prescriptive - the core logic is <300 lines of code and deliberately lacks production features. Feel free to translate these patterns to your language and production stack ([Claude Code](https://docs.claude.com/en/docs/agents-and-tools/claude-code/overview) can help!)

It contains three components:

- `agent.py`: Manages Claude API interactions and tool execution
- `tools/`: Tool implementations (both native and MCP tools)
- `utils/`: Utilities for message history and MCP server connections

## Usage

```python
from agents.agent import Agent
from agents.tools.think import ThinkTool

# Create an agent with both local tools and MCP server tools
agent = Agent(
    name="MyAgent",
    system="You are a helpful assistant.",
    tools=[ThinkTool()],  # Local tools
    mcp_servers=[
        {
            "type": "stdio",
            "command": "python",
            "args": ["-m", "mcp_server"],
        },
    ]
)

# Run the agent
response = agent.run("What should I consider when buying a new laptop?")
```

From this foundation, you can add domain-specific tools, optimize performance, or implement custom response handling. We remain deliberately unopinionated - this backbone simply gets you started with fundamentals.

## Requirements

- Python 3.10+
- Claude API key (set as `ANTHROPIC_API_KEY` environment variable)
- `anthropic` Python library, 2.0 or later
- `mcp` Python library, 2.0 or later

```bash
pip install "anthropic>=2.0.0,<3" "mcp>=2.0"
```
